---
name: short-kebab-case-name
description: What this covers and when to load it, in the words a user would use. One or two sentences. Must not sound like any other skill.
---

# Name

One or two sentences on what a good result looks like here.

## How to do it

The steps that are not obvious, in order, each with the reason behind it. Name the tools to
use. Leave out anything the model would do without being told.

## Rules and why

- A rule, and the reason for it. Hard limits are enforced in the tools. They are listed
  here so the agent can explain an outcome to the user.

## Reference

Link files in this folder for long material (policies, tables, specs), so they are only
read when needed: `reference/policy.md`.

<!--
Before this ships:
- Owner (a named person):
- Eval that covers it (path):
- With and without test: score with the skill ___, without ___. If they match, delete the skill.
- Came from subagent / prompt (path at the commit before the fold):
-->
